# Deploy Claude for Microsoft 365 in Claude for Government
Source: https://claude.com/docs/government/deploy-microsoft-365/configure

Download the Claude for Microsoft 365 manifest from your Claude for Government host and deploy the add-in to users from the Microsoft 365 admin center.

> **Who this is for:** Microsoft 365 administrators who make the Claude for Microsoft 365 add-in available to agency users in Excel, Word, and PowerPoint.

In Claude for Government, Claude for Microsoft 365 is in early access. To request access for your agency, contact your Anthropic representative.

Claude for Microsoft 365 is an Office add-in that opens Claude in a pane beside the workbook, document, or presentation a user is editing. In Claude for Government, Office loads the add-in from your Claude for Government host, and the add-in sends its sign-in and chat traffic to that host. The host is written into the add-in's manifest, a small XML file that tells Office where to load the add-in from. You make the add-in available from the Microsoft 365 admin center by uploading the manifest and assigning it to users. Microsoft 365 Government tenants can't use the public add-in store, so you deploy the manifest yourself (see Microsoft's [guidance for Office Add-ins on government clouds](https://learn.microsoft.com/en-us/office/dev/add-ins/publish/government-cloud-guidance)).

The [Microsoft 365 connector](/docs/government/connectors/microsoft-365), which lets Claude Desktop read your agency's Outlook, OneDrive, SharePoint, and Teams content, is a separate feature with its own setup.

## Before you begin

Confirm each of the following before you deploy the manifest. Your agency's Claude for Government administrators handle the first two.

* **Claude for Microsoft 365 is turned on.** Check the **Claude for Microsoft 365** switch under [Product availability](/docs/government/config/settings#product-availability), for everyone or for [one group](/docs/government/config/overview#turn-a-feature-on-for-one-group). It is off by default. While it is off, users who sign in from the add-in are told that Claude for Microsoft 365 is not turned on for their organization.
* **User accounts exist.** The add-in signs users in to their Claude for Government accounts. Each user needs a [routing rule](/docs/government/tenant-admin/identity-and-access) that covers them and a [seat tier](/docs/government/org-admin/seat-tiers) with at least one model enabled.
* **Office is a supported version.** The add-in needs the Office builds listed under supported versions for [Excel](/docs/office-agents/excel#supported-versions), [Word](/docs/office-agents/word#supported-versions), and [PowerPoint](/docs/office-agents/powerpoint#supported-versions).
* **Devices can reach your Claude for Government host.** Office on every device must reach your Claude for Government host over HTTPS (port 443).
* **Devices can reach Microsoft's Office add-in library.** At startup the pane loads Microsoft's `office.js` library from one of these Microsoft hosts, chosen by the `?officecdn=` parameter you add when you [download the manifest](#download-the-manifest):
  * no `?officecdn=` parameter: `appsforoffice.microsoft.com`
  * `?officecdn=gcc`: `appsforoffice.gcc.cdn.office.net`
  * `?officecdn=gcch`: `appsforoffice.gcch.cdn.office.net`
  * `?officecdn=dod`: `appsforoffice.dod.cdn.office.net`
* **Your telemetry collector accepts the add-in's requests.** When a [**Telemetry endpoint**](/docs/government/config/settings#telemetry-endpoint) is set, the pane on each device sends its telemetry directly to that collector. The collector must be reachable from users' networks and must accept cross-origin requests from your Claude for Government host, which is the add-in's origin.
* **Your connectors accept the add-in's requests.** The pane on each device connects directly to every connector that applies to Claude for Microsoft 365 (see the [**Connectors** card](/docs/government/config/settings#tool-and-connector-cards)). Each connector must be reachable from users' networks and must accept cross-origin requests from your Claude for Government host, which is the add-in's origin.
* **Browsers can reach sign-in.** Sign-in happens in the user's default web browser, not in the pane. Browsers on each device must reach your Claude for Government host, the Claude for Government sign-in service (a separate host that your Anthropic representative provides), and your agency's identity provider. These are the same hosts [Claude Desktop sign-in](/docs/government/deploy-desktop/configure#before-you-begin) needs.
* **You can deploy add-ins in the Microsoft 365 admin center.** Users need the Microsoft 365 Apps versions and Exchange Online mailboxes listed in Microsoft's [requirements for Centralized Deployment](https://learn.microsoft.com/en-us/microsoft-365/admin/manage/centralized-deployment-of-add-ins).

## Download the manifest

Your Claude for Government host serves the manifest at the fixed path `/office/manifest-fedstart.xml`. If you are unsure of your host, ask your Anthropic representative.

```text theme={null}
https://<claude-for-government-host>/office/manifest-fedstart.xml
```

If your tenant is in GCC High or DoD, add `?officecdn=gcch` or `?officecdn=dod` to the end of the address, and in GCC you can add `?officecdn=gcc`. Choose the cloud before your first deployment. To change it later, remove the add-in in the admin center, download the file again with the new parameter, and deploy the new file.

Open the address in a browser and save the file. Open the saved file and check that the `SourceLocation` line names your Claude for Government host. If it doesn't, contact your Anthropic representative. If your host answers to more than one name, pick one name and always download from it. The add-in's identity follows the host name in the address, so files downloaded under two names install as two separate add-ins.

The manifest installs Claude in Excel, Word, and PowerPoint and asks Office for permission to read and change the open document, which is how Claude edits the file a user is working in. The admin center and Office list the add-in as **Claude for Government**, and the ribbon button is labeled **Claude**.

## Deploy from the Microsoft 365 admin center

Microsoft doesn't offer its **Integrated apps** page in its [government clouds](https://learn.microsoft.com/en-us/microsoft-365/admin/manage/test-and-deploy-microsoft-365-apps), so GCC, GCC High, and DoD tenants deploy from **Settings > Add-ins** (Microsoft's [Centralized Deployment](https://learn.microsoft.com/en-us/microsoft-365/admin/manage/centralized-deployment-of-add-ins)). If your admin center shows **Integrated apps** instead, select **Settings > Integrated apps**, select **Upload custom apps**, and choose **Office Add-in** as the app type. In either case, upload the file you saved rather than entering its web address, so that Microsoft's service doesn't have to reach your Claude for Government host.

### Deploy from the Add-ins page

1. Sign in to the Microsoft 365 admin center for your cloud with an account that can deploy add-ins.
2. In the left pane, select **Show all**, then select **Settings > Add-ins**.
3. Select **Deploy Add-in**, then select **Next**.
4. Under **Deploy a custom add-in**, select **Upload custom apps**.
5. Choose the option to upload a manifest file from your device, browse to the `manifest-fedstart.xml` file you saved, and select **Upload**.
6. On the **Configure add-in** page, choose who gets the add-in: **Everyone**, **Specific users/groups**, or **Just me**. Deploying to yourself or a small group first lets you confirm the add-in works on a representative device before a wider rollout.
7. Select **Deploy**.

A deployment can take up to 24 hours to reach every assigned user, and users may need to restart the Office application before the add-in appears. To change who has the add-in or to remove it later, see Microsoft's [Manage add-ins in the Microsoft 365 admin center](https://learn.microsoft.com/en-us/microsoft-365/admin/manage/manage-addins-in-the-admin-center).

## What users see

Once the deployment reaches a user, a **Claude** button appears on the **Home** tab of the ribbon in Excel, Word, and PowerPoint. The add-in is also listed under **Admin Managed** in Office's add-ins window. Selecting the button opens the Claude pane, which shows a **Log in** button.

When the user selects **Log in**, the pane shows a short code and opens the Claude for Government sign-in page in the user's default browser. If the browser doesn't open, the user selects **Continue in browser** under the code. The code is valid for 10 minutes, after which the pane offers **Start over**. In the browser, the user:

1. Enters their agency email address.
2. Signs in through your agency's identity provider.
3. Acknowledges the U.S. Government system-use notification.
4. Checks that the code shown matches the one in the pane, then selects **Approve**.

When the user returns to the pane it shows **You're signed in**, and selecting **Continue** opens Claude. On a user's first sign-in the pane shows a short welcome and a notice to acknowledge before the chat box appears. For what users can do once signed in, see the Claude for Microsoft 365 guides for [Excel](/docs/office-agents/excel), [Word](/docs/office-agents/word), and [PowerPoint](/docs/office-agents/powerpoint). For the settings that apply to the add-in, see [Available settings](/docs/government/config/settings).

To confirm the deployment, sign in as a user you assigned the add-in to, then ask Claude a question about the open file and confirm it answers.